# Welcome
Source: https://claude.com/docs/index

Connect Claude to your tools, teach it how your team works, and put it to work in Slack, on your desktop, in Microsoft 365, or through the Claude API.

Claude.ai documentation

# What do you want to do with Claude?

[Connect my apps and data Connectors](/docs/connectors/getting-started)
[Teach Claude to do tasks my way Skills](/docs/skills/overview)
[Give Claude a goal and check back Cowork](/docs/cowork/overview)
[Put Claude to work in my Slack Claude Tag](/docs/claude-tag/overview)
[Analyze literature and data Claude Science](/docs/claude-science-in-claude/overview)
[Draft decks, emails, and docs Claude for M365](/docs/office-agents/overview)

To start a chat or get back to your chats, open [claude.ai](https://claude.ai).
[Browse all products ](#products)

## All products

[ConnectorsGive Claude access to your tools and data in Google Drive, GitHub, Slack, Microsoft 365, or any MCP server.
Browse connectors ](/docs/connectors/getting-started)

[SkillsTeach Claude how to do something your way with reusable instructions, scripts, and resources it loads when relevant.
Learn about skills ](/docs/skills/overview)

[PluginsBundle skills, connectors, and more into shareable packages for chat, Cowork, and Claude Code.
Explore plugins ](/docs/plugins/overview)

[CoworkHand Claude a goal on your desktop and come back to completed work, from polished documents to organized files and synthesized research.
Get Cowork ](/docs/cowork/overview)

[Claude TagAdd Claude to Slack channels as a teammate your whole team can see, steer, and hand work to.
Set up Claude Tag ](/docs/claude-tag/overview)

[Claude ScienceRun literature reviews, data analyses, and computational workflows in Claude.
Set up Claude Science ](/docs/claude-science-in-claude/overview)

[Claude for M365Use Claude inside Word, Excel, PowerPoint, and Outlook, with answers based on your organization's documents.
Set up Claude for M365 ](/docs/office-agents/overview)

[Claude on third-party platformsGet the full Claude Desktop experience, including Cowork, with model inference through Google Cloud's Agent Platform, Amazon Bedrock, Microsoft Foundry, or a gateway you operate.
Deploy Claude Desktop ](/docs/third-party/claude-desktop/overview)

[Claude for GovernmentSet up and manage Claude for your agency, with tenant, organization, seat, and credit administration.
Manage Claude for Government ](/docs/government/overview)

**What's new:** the [Cowork changelog](/docs/cowork/changelog) and the [Claude Desktop configuration changelog](/docs/third-party/claude-desktop/configuration-changelog).

## Which product do you need?

Start from what you're trying to do:

“I want Claude to see my files, Slack messages, calendar, or codebase”

Connectorsaccess to your tools and data

[Open](/docs/connectors/getting-started)

“I want Claude to read my Outlook mail and OneDrive files”

Microsoft 365 connectoryour Microsoft 365 data in chat, not the Office apps

[Open](/docs/connectors/microsoft/365)

“I want to turn a document into a slide deck”

Claude for M365drafting decks, docs, and email inside the Office apps

[Open](/docs/office-agents/overview)

“I want Claude to do this task the way my team does it”

Skillsinstructions and scripts for a task

[Open](/docs/skills/overview)

“I want to share a ready-made setup with my whole team”

Pluginsbundled skills and connectors for chat, Cowork, and Claude Code

[Open](/docs/plugins/overview)

“I want my whole channel to see and steer Claude’s work”

Claude TagClaude in your team’s Slack

[Open](/docs/claude-tag/overview)

“I want Claude to run through my own cloud provider”

Claude on third-party platformsClaude Desktop through your cloud provider

[Open](/docs/third-party/claude-desktop/overview)

“I want to build a plugin or connector for other people”

Build for Claudebuild a plugin and list it in Anthropic’s directory

[Open](/docs/build/overview)

“I’m using Claude Code in my terminal”

Claude Code (opens in a new tab)Claude in your terminal and IDE

[Open](https://code.claude.com/docs)

## Create an account

1Go to [claude.ai (opens in a new tab)](https://claude.ai)2Select **Continue with Google** or enter your email address3Follow the prompts to complete registration

All plans have access to the [Connectors Directory](/docs/connectors/directory). Free plans can also add one [custom connector](/docs/connectors/custom/add-unlisted#add-a-connector-by-url). Compare [Claude plans and pricing (opens in a new tab)](https://claude.com/pricing).Claude for Government access is set up by your agency's administrators, so you don't need to create an account. See the [Claude for Government guide](/docs/government/overview).

## Building with Claude

[Build for ClaudeBuild a plugin people use inside Claude and list it in Anthropic’s directory.](/docs/build/overview)

[Claude Platform (opens in a new tab)Manage your API access, usage, and billing.](https://platform.claude.com)

[Claude API documentation (opens in a new tab)API reference, model guides, and prompt engineering.](https://platform.claude.com/docs)

[Claude Code (opens in a new tab)Code with Claude as an agentic tool in your terminal and IDE.](https://code.claude.com/docs)

[Claude Academy (opens in a new tab)Free guided courses with certificates of completion, from everyday Claude use to Cowork, Claude Code, and the API.](https://academy.claude.com/)